# Claude Code Troubleshooting Guide

Quick solutions for common Claude Code issues related to telemetry and ROI measurement.

## Telemetry Issues

### Telemetry Not Working

**Problem**: Metrics not appearing in Prometheus/Grafana after setup.

**Solutions**:
1. Verify telemetry is enabled:
   ```bash
   export CLAUDE_CODE_ENABLE_TELEMETRY=1
   ```

2. Test with console output first:
   ```bash
   export OTEL_METRICS_EXPORTER=console
   export OTEL_METRIC_EXPORT_INTERVAL=1000
   claude -p "test"
   ```
   You should see metric output in the console.

3. Check your OTLP endpoint is accessible:
   ```bash
   curl -v http://localhost:4317
   ```

4. Verify all required environment variables:
   ```bash
   echo $CLAUDE_CODE_ENABLE_TELEMETRY  # Should be 1
   echo $OTEL_METRICS_EXPORTER          # Should be otlp
   echo $OTEL_EXPORTER_OTLP_ENDPOINT    # Should be your collector endpoint
   ```

### Claude Code Hanging After Enabling Telemetry

**Problem**: Claude Code becomes unresponsive after enabling telemetry.

**Solutions**:
1. Try a clean installation:
   ```bash
   npm uninstall -g @anthropic-ai/claude-code
   npm install -g @anthropic-ai/claude-code
   ```

2. Clear Claude Code cache and config:
   ```bash
   rm -rf ~/.config/claude-code/
   ```

3. Restart Claude Code with fresh configuration

## Installation Issues

### Permission Errors on Linux

**Problem**: `npm install -g` fails with permission errors.

**Solution**: Create a user-writable npm prefix:
```bash
# Save existing global packages
npm list -g --depth=0 > ~/npm-global-packages.txt

# Create user directory for npm
mkdir -p ~/.npm-global
npm config set prefix ~/.npm-global

# Add to PATH (use ~/.zshrc for zsh)
echo 'export PATH=~/.npm-global/bin:$PATH' >> ~/.bashrc
source ~/.bashrc

# Install Claude Code
npm install -g @anthropic-ai/claude-code
```

### Auto-Update Failures

**Problem**: Claude Code can't update automatically.

**Solutions**:
1. Follow the npm permission fix above
2. Or disable auto-updater:
   ```bash
   export DISABLE_AUTOUPDATER=1
   ```

## Authentication Issues

**Problem**: Repeated authentication prompts or login failures.

**Solutions**:
1. Force a clean logout and login:
   ```bash
   claude /logout
   # Close terminal
   # Open new terminal
   claude
   ```

2. If issues persist, clear auth data:
   ```bash
   rm -rf ~/.config/claude-code/auth.json
   claude
   ```

## Performance Issues

### High Memory Usage with Large Codebases

**Problem**: Claude Code consumes excessive resources.

**Solutions**:
1. Use `/compact` regularly to reduce context size
2. Close and restart between major tasks
3. Add build directories to `.gitignore`:
   ```gitignore
   node_modules/
   dist/
   build/
   .next/
   ```

### Commands Hanging or Freezing

**Problem**: Claude Code becomes unresponsive during operations.

**Solutions**:
1. Press `Ctrl+C` to cancel current operation
2. If unresponsive, close terminal and restart
3. For JetBrains IDEs (IntelliJ, PyCharm):
   - Go to Settings → Tools → Terminal
   - Click "Configure terminal keybindings"
   - Remove "Switch focus to Editor" shortcut
   - This fixes ESC key not working

## Common Metric Collection Issues

### No Metrics in Prometheus

**Problem**: Prometheus shows no data despite telemetry being enabled.

**Solutions**:
1. Check docker containers are running:
   ```bash
   docker-compose ps
   ```

2. Verify Prometheus can reach the OTEL collector:
   ```bash
   curl http://localhost:8888/metrics
   ```

3. Check for firewall issues blocking port 4317

### Incorrect Cost Calculations

**Problem**: Cost metrics don't match expected values.

**Note**: Cost metrics are approximations. For official billing:
- Anthropic API users: Check Anthropic Console
- AWS users: Check AWS Cost Explorer
- Google Cloud users: Check GCP Billing

## Getting Help

If these solutions don't resolve your issue:

1. Run diagnostics:
   ```bash
   claude /doctor
   ```

2. Report bugs:
   ```bash
   claude /bug
   ```

3. Check the official documentation:
   - [Claude Code Troubleshooting](https://docs.anthropic.com/en/docs/claude-code/troubleshooting)
   - [Claude Code GitHub Issues](https://github.com/anthropics/claude-code/issues)

4. For telemetry-specific issues:
   - Review your OTEL collector logs
   - Check Prometheus targets at http://localhost:9090/targets
   - Verify your organization's firewall rules